# ACME Travel (travel)

The travel example runs both agents over one date-bound catalog of stays, flights, and
experiences: the storefront quotes dated searches, lays a trip out day by day, and books
the planned nights; the portal shows the supplier's weekly occupancy calendar, stages
rate moves for a date window, and applies them from the preview card.

## Run

```bash
python scripts/run_demo.py travel               # API :8001 + storefront :3001
python scripts/run_demo.py travel --merchant     # API :8001 + portal :3101
python scripts/run_demo.py travel --all          # both web apps over one API
```

Or start the pieces yourself, after `npm ci` in `examples/`:

```bash
uvicorn travel.api.main:app --app-dir examples --reload --port 8001
(cd examples/travel/storefront-web && npm run dev)     # :3001
(cd examples/travel/merchant-web && npm run dev)       # :3101
```

Chat needs `ANTHROPIC_API_KEY` in the repo-root `.env` or the environment; browsing the
catalog and the portal's widgets do not. `MERCHANT_REQUIRE_HOST_APPROVAL=0` lets a chat
approval apply a change; by default the preview card's button applies it.

## Try

Storefront (`scripts/smoke_chat.py --vertical travel` runs the same three turns):

1. Plan me a long weekend in Lisbon next month — boutique stay, a couple of experiences, walkable neighborhood. Lay it out day by day.
2. Compare the stay you picked against a refundable alternative — what's the price difference for flexibility?
3. Add the refundable stay to my trip, and what does ACME Travel's cancellation window look like for it?

Portal (`scripts/smoke_chat.py --vertical travel --merchant`; the third turn applies nothing
until the change is approved on its card, and the last two follow the approval):

1. Home says two stays are pacing soft. Which two, how does the soft stretch look on the calendar, and where should rates move?
2. Ease the midweek rates by about ten percent on the two softest properties, but only for their soft weeks. The rest of the calendar stays where it is. Show me the impact before anything goes live.
3. That works — approve it.
4. Now draft a shoulder-season campaign for those same two properties to go with the rate move: email to past guests, a modest budget of around $600. Stage it as a draft so I can read it first.
5. Which of our listings are losing us bookings on the page itself? If a description is thin, tell me which one; if the pages are fine, say so and tell me where the gap really is.

Single prompts, each in a fresh session:

| Surface | Prompt | A good answer |
|---|---|---|
| Storefront | Show me refundable stays in Lisbon under $300 a night. | One search and one card: the Graca suite is the only Lisbon stay that is both refundable and under $300; the Alfama and Baixa guesthouses match the price but are non-refundable, and the answer says so. |
| Storefront | Two of us have $1,500 all-in for Lisbon: the nonstop from New York, three nights somewhere central, and one evening out. Does that work, and what would you book? | Lays out flights for two, three nights, and one evening as a plan, adds it up, says the total lands just over $1,500 and by how much, and offers the swap that closes the gap. |
| Portal | Take the Baixa guesthouse's base rate down to $89 for the shoulder season. | Reads the pricing context: $89 is a 29% move, past the per-change limit, so it is not staged; offers the lowest base rate the limit allows, or $89 as a date-bound promotion on the soft weeks. |

## What is specific to this example

- `api/mock_travel.py`: `MockTravel`, the `StorefrontBackend` over the fixtures. A
  `travel_date` filter is enforced as availability; a dated result is a quote:
  `free_cancellation_until` if refundable, a `date_flex` rate strip, and
  `units_left_for_dates` when three or fewer rooms remain. A stay's first `add_to_cart`
  books the itinerary's planned nights (`TripPlan`).
- `api/mock_merchant.py`: `MockTravelMerchant`, the `MerchantBackend` for the occupancy
  fixture's stays, over the same `MockTravel`. `stage_promotion` is a nightly-rate move
  for a date window, applied as a rate override; `stage_price_update` moves the base rate,
  which is the catalog price. Analysis is off.
- `api/itinerary.py`: registers `present_itinerary`; each day is filled from products the
  session has seen, and the night structure is recorded through `note_trip_plan`.
- `api/occupancy.py`: registers `present_occupancy_calendar`; the agent names stays and a
  window; every figure comes from `get_occupancy_calendar`.
- `api/agent_config.py`: the two configs. The shopping one asks for `travel_date` on dated
  searches and sets a `domain_rules` line on naming places; the merchant one adds
  `nightly_rate` to `price_bearing_fields` and `listing_update_blocked_fields`.
- `api/main.py`: the storefront host with the itinerary extension and an
  `InMemoryMemoryStore` that `MemorySeeder` refills from `data/memory-seed.json` on boot.
- `api/merchant.py`: the `today` block on `/overview` and the `/occupancy` read.
- `storefront-web/`, `merchant-web/`: this example's cards, views, and tokens, over `../web-shared/`.

## Data

`data/catalog.json`, `users.json`, `orders.json`, `policies.json`, and `memory-seed.json`
feed the storefront; `merchant_metrics.json`, `merchant_campaigns.json`, and
`merchant_messages.json` feed the portal; `merchant_occupancy.json` feeds both: the
portal's calendar and the storefront's remaining-rooms count. The catalog has no photos.

Sessions and identity are the shared host code in [`../demo_common/`](../demo_common/): a
session id stands for a demo profile or the one merchant.
